<!-- Copyright 2026 Anthropic PBC -->
<!-- SPDX-License-Identifier: Apache-2.0 -->

I want to build a bill-splitting app, can you help me brainstorm with me on who the audience is, and then interview me in-depth using the AskUserQuestion tool about what to build, focusing on  pulling out any ambiguities to create a spec.
